> ⚠ **No longer maintained.** This tutorial was written for models that have been retired, and this repository will be archived on or after December 21, 2026. See [Prompting best practices](https://platform.claude.com/docs/en/build-with-claude/prompt-engineering/claude-prompting-best-practices) and [Claude Academy](https://academy.claude.com).

# Welcome to Anthropic's Prompt Engineering Interactive Tutorial

## Course introduction and goals

This course is intended to provide you with a comprehensive step-by-step understanding of how to engineer optimal prompts within Claude.

**After completing this course, you will be able to**:
- Master the basic structure of a good prompt 
- Recognize common failure modes and learn the '80/20' techniques to address them
- Understand Claude's strengths and weaknesses
- Build strong prompts from scratch for common use cases

## Course structure and content

This course is structured to allow you many chances to practice writing and troubleshooting prompts yourself. The course is broken up into **9 chapters with accompanying exercises**, as well as an appendix of even more advanced methods. It is intended for you to **work through the course in chapter order**. 

**Each lesson has an "Example Playground" area** at the bottom where you are free to experiment with the examples in the lesson and see for yourself how changing prompts can change Claude's responses. There is also an [answer key](https://docs.google.com/spreadsheets/d/1jIxjzUWG-6xBVIa2ay6yDpLyeuOh_hR_ZB75a47KX_E/edit?usp=sharing).

Note: This tutorial uses our smallest, fastest, and cheapest model, Claude 3 Haiku. Anthropic has [two other models](https://docs.anthropic.com/claude/docs/models-overview), Claude 3 Sonnet and Claude 3 Opus, which are more intelligent than Haiku, with Opus being the most intelligent.

*This tutorial also exists on [Google Sheets using Anthropic's Claude for Sheets extension](https://docs.google.com/spreadsheets/d/19jzLgRruG9kjUQNKtCg1ZjdD6l6weA6qRXG5zLIAhC8/edit?usp=sharing). We recommend using that version as it is more user friendly.*

When you are ready to begin, go to `01_Basic Prompt Structure` to proceed.

## Table of Contents

Each chapter consists of a lesson and a set of exercises.

### Beginner
- **Chapter 1:** Basic Prompt Structure

- **Chapter 2:** Being Clear and Direct  

- **Chapter 3:** Assigning Roles

### Intermediate 
- **Chapter 4:** Separating Data from Instructions

- **Chapter 5:** Formatting Output & Speaking for Claude

- **Chapter 6:** Precognition (Thinking Step by Step)

- **Chapter 7:** Using Examples

### Advanced
- **Chapter 8:** Avoiding Hallucinations

- **Chapter 9:** Building Complex Prompts (Industry Use Cases)
  - Complex Prompts from Scratch - Chatbot
  - Complex Prompts for Legal Services
  - **Exercise:** Complex Prompts for Financial Services
  - **Exercise:** Complex Prompts for Coding
  - Congratulations & Next Steps

- **Appendix:** Beyond Standard Prompting
  - Chaining Prompts
  - Tool Use
  - Search & Retrieval
